<!-- Copyright 2026 Anthropic PBC -->
<!-- SPDX-License-Identifier: Apache-2.0 -->

Read ../phase-1-planning for its spec file, then help me figure out the overall design of this app. Explore 4 different designs, and create a set of HTML files with important screens for each.
